# Admins
Source: https://claude.com/docs/government/tenant-admin/admins

Tenant administrator access: what it grants, who can be added, how to add or remove an administrator, and the safeguards on the list.

> **Who this is for:** Tenant administrators who manage who else has tenant-level administrative access.

## How tenant admin access works

**Tenant administrator** is a specific membership list, separate from any role someone holds inside an organization. Being on this list grants access to every page in the tenant admin portal: creating organizations, configuring sign-in and provisioning, writing routing rules, distributing seats, setting spend caps, and setting tenant-wide configuration. It also lets the person open any organization's admin view and act on that organization's behalf.

Adding someone here doesn't make them an owner of any organization, and making someone an organization owner doesn't put them on this list. A tenant administrator doesn't have to belong to any organization or hold a seat. An administrator in no organization shows as **No organization** here and can't use Claude until they [join one](/docs/government/tenant-admin/identity-and-access#accounts-in-no-organization).

Tenant administrators get an email when one of them adds or removes an administrator. They also get one when [directory sync](/docs/government/tenant-admin/identity-and-access#scim-provisioning) changes the address of a tenant administrator or Primary Owner, or turns a tenant administrator's account off or on.

## Adding a tenant administrator

In the **Add admin** section, start typing a name or email address and select the person from the results, then click **Grant admin** and confirm. The change takes effect immediately; the next time that person loads the portal, the tenant admin view is available to them. Adding tenant administrators is self-service and does not require any action from Anthropic.

The search covers everyone in your tenant with an active account, whatever their role.

Until [single sign-on](/docs/government/tenant-admin/identity-and-access#single-sign-on) is connected, you can also add someone who has no account yet. Enter their address at a [verified domain](/docs/government/tenant-admin/identity-and-access#domains) under **Not in the search? Add by email address** and click **Add tenant admin**. Then ask them to request an [emailed sign-in link](/docs/government/tenant-admin/identity-and-access#emailed-sign-in-link).

## Removing a tenant administrator

Click **Remove** next to a name to revoke their tenant admin access. The change takes effect immediately. The person keeps their account and whatever organization role they have, but loses access to this portal. Unless they are an organization's [Primary Owner](/docs/government/org-admin/users#understanding-roles), they can also no longer use an [emailed sign-in link](/docs/government/tenant-admin/identity-and-access#emailed-sign-in-link).

* You can't remove the last remaining tenant administrator. This protects your tenant from losing all administrative access.
* Once single sign-on is connected, you can't remove the last tenant administrator whose address is at a verified domain.
* You cannot remove yourself from the list. If your own access needs to be removed, ask another tenant administrator to do it.
* When an administrator leaves, remove them here. A deactivation from your directory doesn't take them off this list.
* Any [admin API key](/docs/government/org-admin/admin-api-keys#rotate-or-revoke-a-key) that a removed administrator created or was given keeps working until you revoke it.
* If the only person on this list leaves your agency or loses account access, contact Anthropic to have a new tenant administrator appointed.

## Emails from Anthropic

Anthropic emails administrators about service incidents and product updates. These emails show **Claude for Government** as the sender and come from the same address as [emailed sign-in links](/docs/government/tenant-admin/identity-and-access#emailed-sign-in-link).