# Analytics at the tenant level
Source: https://claude.com/docs/government/tenant-admin/analytics

See usage and estimated spend across your tenant by organization, member, product, or model, and download the figures as CSV files.

> **Who this is for:** Tenant administrators who report on usage and estimated spend across the organizations in their tenant. If you manage a single organization, see the [Analytics](/docs/government/org-admin/analytics) page in the organization admin portal instead.

The **Analytics** page in the tenant admin portal is in beta.

## Load usage across organizations

1. In the [tenant admin portal](/docs/government/tenant-admin/overview), go to **Analytics**. If you don't see the tab, contact your Anthropic representative. The page loads the last 30 days.
2. To change the days, set **First day** and **Last day**. Days are in UTC. The range must fall within the last 365 days, counting today, and can't start before July 1, 2026.
3. To leave an organization out of the figures and the CSV files, clear its checkbox in the **Organizations** list.
4. Under **Group by**, select **Organization**, **Product**, or **Model**. For a range of up to 31 days, you can also group by **Member**, combine groupings, and set **Each row covers** to **Per day**.
5. Click **Apply**.

## What tenant-level analytics figures cover

* **Estimated spend**: usage on [self-managed tiers](/docs/government/org-admin/seat-tiers#anthropic-managed-versus-self-managed-tiers), before any discount in your agreement. It's an [estimate](/docs/government/org-admin/analytics-api#what-the-estimated-cost-covers), not your invoice.
* **Requests and tokens**: usage on both Anthropic-managed and self-managed tiers.
* **Active users**: users whom Claude answered at least once in the range.
* **Members with usage**: users with any usage in the range. Opening Claude Desktop counts as usage.
* **Deactivated organizations**: listed with the others, and their usage counts in the totals.
* **Billing accounts**: the [billing account](/docs/government/overview#billing-accounts) that each organization uses today.
* **Time**: the figures include today's usage and run one to two hours behind. They can still rise later, so keep the files that you report from.

For the same UTC days, an organization's requests, tokens, and any estimated spend match its [Analytics API](/docs/government/org-admin/analytics-api) totals. The [Analytics](/docs/government/org-admin/analytics) page in the organization admin portal can show different figures, for the reasons in [When totals differ from the Analytics page](/docs/government/org-admin/analytics-api#when-totals-differ-from-the-analytics-page).

## Download tenant analytics as CSV files

[Load the days and organizations](#load-usage-across-organizations) that the files should cover, then click **Download CSV** and choose a file:

* **This table**, for ranges of up to 31 days: the table that you loaded, up to 50,000 rows. If the table has one row per organization, the menu leaves this file out, and **By organization** has the rows.
* **Totals**: one line for all of the selected organizations together.
* **By billing account**: a line for each [billing account](/docs/government/overview#billing-accounts) with a selected organization. The file is in the menu if your tenant's organizations use more than one billing account.
* **By organization**: a line for each selected organization, even one with no usage.
* **By organization, product, and model**: a line for each organization, product, and model with usage.

In the **By organization** and **By billing account** files, a user who moved between organizations can be counted in more than one line, so the columns that begin with `active_users` can't be added up. For a count without repeats, use `active_users_counted_once` in the **Totals** file.

`period_end_utc` is midnight after the last day that the line covers, or the hour that the figures run up to if that's earlier. In the **This table** file, it's always midnight.

Every file but **This table** has `spend_covers`, which says which requests `estimated_spend_usd_before_discounts` covers:

* `all_requests`: all of the line's requests.
* `self_managed_only`: the requests on self-managed tiers, not those counted in `anthropic_managed_tier_requests`.
* `none_all_anthropic_managed`: none. All of the line's requests ran on Anthropic-managed tiers, and the amount is empty.
* `no_usage`: the line has no requests.

In the **This table** file, `estimated_spend_usd` is the same estimate, with 0 for usage on Anthropic-managed tiers.

If a script reads the files, set it to expect UTF-8 with a byte order mark.