# Config at the tenant level
Source: https://claude.com/docs/government/tenant-admin/configuration

Set tenant-wide defaults for product behavior, lock settings so organizations can't change them, and preview how a change affects each organization.

> **Who this is for:** Tenant administrators who set and enforce product settings across every organization in their tenant.

In the tenant view of the admin portal, go to **Settings > Config** to set tenant-wide defaults for product behavior, [lock](/docs/government/config/overview#locks) settings so organizations can't change them, and [preview](/docs/government/config/overview#previewing-impact) how a change would affect each organization.

The Config page works the same way at the tenant and organization levels, with the same list of settings. See [How Config works](/docs/government/config/overview) for how levels, locks, and groups combine, and [Available settings](/docs/government/config/settings) for what each setting does.

To open an organization's Config page and act on that organization's behalf, select **Switch to org view**, choose the organization, and go to **Settings > Config**.