# Billing
Source: https://claude.com/docs/government/tenant-admin/credits

See each billing account's credit balance and set per-organization spend caps, with what a cap counts, what it stops, and when a change takes effect.

> **Who this is for:** Tenant administrators who monitor billing-account balances and set spend caps on organizations.

The **Billing** page shows each billing account's **available balance** and any credit that [expired unspent](/docs/government/org-admin/billing#billing-account) since credit was last added. This is also where you set per-organization spend caps, which limit how much any one organization can draw from its account.

> [!NOTE]
>
> The **Billing** tab appears in the navigation only when credits apply to your tenant.

## How billing works

A **billing account** is a funding pool that Anthropic sets up for your tenant. It holds a dollar balance of credit, and Anthropic adds credit to the account as part of your agency's procurement. Each organization is linked to exactly one billing account, and several organizations may share the same one. Usage on [self-managed seat tiers](/docs/government/org-admin/seat-tiers#anthropic-managed-versus-self-managed-tiers) draws directly from the billing account's balance. When the balance runs low, [alerts](/docs/government/org-admin/billing#billing-account) are emailed to an organization's owners, or to tenant administrators if it has no owners.

A spend cap limits how much one organization can spend from its billing account in a 5-hour or 7-day window.

* **What a cap counts.** Spend caps apply to usage on self-managed seat tiers. Usage on Anthropic-managed seat tiers is covered by the seat price rather than drawn from the account balance, so it is not counted against a cap.
* **Who is affected.** An organization that hits a spend cap does not affect other organizations on the same account. An account running out of balance stops usage on self-managed tiers in every organization on it.
* **Who sets caps.** Spend caps are set by tenant administrators. Organization owners can see their own caps on their organization's [Billing](/docs/government/org-admin/billing) page, but cannot change them.

## Setting a spend cap

In a billing account's **Spend caps** section, click an organization's row to expand the editor, enter a dollar amount for the **5-hour cap**, the **7-day cap**, or both, and click **Save caps**.

* Leave a cap blank for no limit on that window.
* Both caps apply at the same time. An organization's usage is refused once either cap is reached, until that window resets.
* A cap of \$0 refuses the organization's requests billed to the account until you raise or clear the cap.

Changes take effect immediately. Raising or clearing a cap admits the organization's next request. Lowering a cap below the organization's current window usage refuses its next request until the window resets.