# Identity and access
Source: https://claude.com/docs/government/tenant-admin/identity-and-access

Verify domains, connect single sign-on and SCIM, write the routing rules that place people in organizations, and look up what a sign-in error page means.

> **Who this is for:** Tenant administrators who connect the deployment to their agency's identity provider and control which organization each person belongs to.

Identity and access are configured once here and shared by every organization in your tenant.

> [!NOTE]
>
> These cases are covered on other pages:
>
> * **Setting up a new tenant**: see [Tenant setup wizard](/docs/government/tenant-admin/setup-wizard)
> * **Mapping directory groups to seat tiers and roles**: see [Group mappings](/docs/government/org-admin/provisioning)

## Domains

Claude for Government routes users to your tenant by the domain of their email address, so at least one domain must be verified before members can sign in. While Anthropic is finishing initial setup of your tenant, or if Anthropic has deactivated it, sign-in is disabled for everyone, and only Anthropic can change that. Once a tenant administrator can sign in, that setup is finished.

Your tenant can have more than one domain, and a verified domain can belong to only one tenant. However many domains are verified here, your tenant has one set of [admin portals](/docs/government/tenant-admin/overview#tenants-and-organizations), and the [routing rules](#routing-rules) decide which organization each person joins.

Domains that Anthropic registered on your behalf during onboarding are already verified. To add one yourself, enter the domain in the **Claim a domain** field and click **Claim**. You will be shown a DNS TXT record to publish on that domain; once the record is live, click **Verify now** and the domain becomes active.

> [!WARNING]
>
> Verify the domain of your own email address first, or you can lose access. If your agency doesn't own that domain, contact your Anthropic representative before you verify any domain.

* **Verification delay.** DNS changes take time to propagate, so try again shortly if verification does not succeed on the first attempt.
* **After verification.** Keep the DNS TXT record in place while you are using Claude for Government.
* **Subdomains.** A subdomain is a separate domain, so verifying `example.gov` doesn't cover email addresses at `sub.example.gov`.
* **Removal.** To withdraw an unverified claim, click **Withdraw** next to it. To remove a verified domain, contact Anthropic.

## Single sign-on

Members sign in through your agency's identity provider (for example, Microsoft Entra, Okta, or ADFS), which needs to support SAML 2.0 or OpenID Connect (OIDC). To connect single sign-on, you need a [verified domain](#domains) and a tenant administrator whose email address is at one. If you have no such administrator, [add one by email address](/docs/government/tenant-admin/admins#adding-a-tenant-administrator) and have them sign in before you connect.

You register Claude for Government as an application in your identity provider, then enter your provider's connection details here. Once connected, sign-ins are redirected to your provider. A second sign-in from the same browser within a few minutes, such as connecting Claude Desktop right after signing in on the web, may not be redirected again.

Only one protocol is active at a time. Use the **OIDC** and **SAML** tabs to switch between the two forms; saving one replaces the other.

> [!WARNING]
>
> Saving a new single sign-on configuration takes effect immediately and applies to everyone, including you. After saving, select **Test sign-in** to check the connection with your own account while you stay signed in. If single sign-on fails, Primary Owners and tenant administrators can use the [emailed sign-in link](#emailed-sign-in-link).

### Register in your identity provider

Copy the following values from the card into your identity provider when you create the application there:

* **Redirect URI / ACS URL** is where your identity provider sends the user back after authentication. The same value is used whether you choose OIDC (where it's called the Redirect URI) or SAML (where it's called the Assertion Consumer Service URL).
* **SP Entity ID / Audience** is the unique identifier your identity provider uses to recognize this application. Providers label this field differently; it may appear as Identifier, Entity ID, or Audience URI.

For SAML, **More values your IdP may ask for** lists the remaining details some providers request. After you save a SAML connection, an **SP metadata URL** appears alongside these values.

### Connect with OIDC

If your identity provider supports OpenID Connect, fill in the OIDC section:

* **Client ID** is the application ID your identity provider assigned when you registered the app.
* **Client secret** is the secret your identity provider generated for that application. It is stored securely and never shown again after you save.
* **Authorization URL**, **Token URL**, **Issuer**, and **JWKS URL** are your identity provider's OIDC endpoints. Copy them exactly from your provider's OpenID Connect discovery document, whose address ends in `/.well-known/openid-configuration`. For Microsoft Entra, the Issuer ends in `/v2.0`.

### Connect with SAML

If your identity provider uses SAML, fill in the SAML section instead. Your provider must sign the SAML assertion, not only the response.

* **IdP metadata XML** is the federation metadata document for your identity provider. Download the XML file from your provider and paste the full document into the field. The metadata is read from what you paste; it is never fetched from a URL. When your identity provider rotates its signing certificate, download the new metadata XML, paste it into the **IdP metadata XML** field, and click the **Update** button.

Once SAML is active, the card shows the Entity ID and SSO URL extracted from your metadata so you can confirm the connection is pointing where you expect.

### Attribute mapping (advanced)

Open the **Attribute mapping** panel in the OIDC or SAML section if the email, first-name, or last-name fields arrive under different names than the defaults. For OIDC the defaults are the standard `email`, `given_name`, and `family_name` claims; for SAML the email default covers the common attribute names, and the name defaults are `firstName` and `lastName`.

Claude for Government identifies a person at single sign-on from what your identity provider returns, not from the email address they type, so typing an alias doesn't create a second account. A separate identity in your identity provider that has its own email address gets its own account when your [routing rules](#routing-rules) place it.

### Where sign-in starts

People start sign-in from a Claude app, such as Claude Desktop (**Sign in with your organization**), or from the web portal in a browser, and Claude for Government then sends them to your identity provider. Starting from the application's tile in your provider's app portal (such as Microsoft My Apps), or from a sign-in test in your provider's admin console, is not supported.

### Emailed sign-in link

There is no local break-glass account or stored password. Primary Owners and [tenant administrators](/docs/government/tenant-admin/admins) can sign in to the web portal without single sign-on, whether or not it is connected: they request a single-use link with **Email me a sign-in link** on the web portal's sign-in page.

Until your tenant has a verified domain, only tenant administrators can get a link. Once it has one, request the link with an address on one of your tenant's [verified domains](#domains). The **Check your email** page appears whether or not a link is sent.

## SCIM provisioning

<video aria-label="Video walkthrough: Directory sync (SCIM) and group mappings" />

Video: Directory sync (SCIM) and group mappings (1 min 36 s). Narrated with an AI-generated voice, with on-screen captions.

[Transcript](/docs/government/video-walkthroughs#directory-sync-scim-and-group-mappings)

SCIM is the standard protocol identity providers use to push users and groups to a connected service automatically, so that accounts are created, updated, and deactivated in step with your agency's directory. Connecting SCIM is optional; without it, users are created the first time they sign in. With SCIM connected, a person your directory has never sent still gets an account the first time they sign in, if a [sign-in rule](#sign-in-rules) covers them. People join your tenant by signing in or through your directory.

[Provisioning rules](#provisioning-rules-scim), [group mappings](/docs/government/org-admin/provisioning), and [group-specific settings](/docs/government/config/overview#group-specific-settings) need SCIM, because they act on the [directory groups](#directory-groups) your identity provider pushes. Model access and usage limits come from each person's [seat tier](/docs/government/org-admin/seat-tiers), which an organization owner can assign on the [Users](/docs/government/org-admin/users) page without SCIM.

### Connect your directory

SCIM provisioning is configured entirely from this page, with no action needed from Anthropic. You need at least one [verified domain](#domains) before you can generate a SCIM token.

* **SCIM base URL** is the address your identity provider pushes user and group updates to. You'll paste this value into your identity provider's provisioning settings, where Microsoft Entra calls it the *Tenant URL* and Okta calls it the *SCIM connector base URL*.
* **SCIM secret token.** Your identity provider authenticates to the SCIM address with a bearer token that you generate here. Click **Generate token** to create one, then paste the value into your identity provider's *Secret Token* (or equivalent) field.

> [!WARNING]
>
> The full token value is shown **only once**, immediately after you create it. Copy it into your identity provider before clicking Done. If you lose the value, generate a new token and revoke the old one.

Afterward the token table shows only a short hint (the last few characters) of each token. You can keep more than one token active at a time, which lets you rotate without an outage: generate a new token, update your identity provider to use it, confirm a sync succeeds, and then revoke the old one. Revoking a token takes effect immediately.

### Existing accounts when you connect SCIM

Connecting SCIM keeps existing accounts. A directory entry links to the account with the same email address when a [provisioning rule](#provisioning-rules-scim) names that person's organization, or at the latest at their next sign-in once they are in an organization. There is no need to delete an account first. A deactivation in your directory reaches the account once it is linked. Until then, while the account is active, your directory's request to deactivate, delete, or change the email address of that user is refused with a 409 error. Have your directory resend it once the account is linked or, for someone who has left, once an Owner has [deactivated the account](/docs/government/org-admin/users#deactivated-users).

Have your identity provider send, as the primary SCIM email, the address each person signs in with. A new entry with a different address creates a second account once a provisioning rule places it, and a deactivation in your directory doesn't reach the account they use. For users managed by your directory, the email address shown in Claude for Government is kept in step with your directory, and the sign-in token's email is ignored.

### Directory groups

Once your identity provider has pushed groups over SCIM, they appear here with their member counts. The order you set here is the priority used for group-level configuration on the [Config](/docs/government/config/overview#group-specific-settings) page and for [seat-tier mappings](/docs/government/org-admin/provisioning#how-mappings-are-applied). Reordering groups can change the seat tier of members who belong to more than one group mapped to a seat tier in their organization, without waiting for the next directory sync.

## Routing rules

<video aria-label="Video walkthrough: Organizations, seats, and routing rules" />

Video: Organizations, seats, and routing rules (1 min 37 s). Narrated with an AI-generated voice, with on-screen captions.

[Transcript](/docs/government/video-walkthroughs#organizations-seats-and-routing-rules)

A **routing rule** is an instruction of the form "if a person matches this condition, place them in this organization." A new person whom no routing rule matches is refused: there is no default organization and no fallback. To send people to an organization by group, use a [provisioning rule](#provisioning-rules-scim). Before you remove or reorder a sign-in rule, read [When rules move people](#when-rules-move-people).

Sign-in also refuses a new person whose email domain isn't one of your tenant's [**verified domains**](#domains).

A person can arrive by signing in or through your directory, and each way has its own rule list:

* **Sign-in rules** run each time a person signs in.
* **Provisioning rules** run when your directory creates or updates someone through SCIM. They match on synced directory groups, and a change takes effect after you save it, without waiting for the next directory sync.

Until at least one rule is added, no new person can sign in, and a banner on the page says that no routing rules are configured.

### Sign-in rules

An **email domain** rule matches the domain of the user's email address exactly. You choose from your tenant's verified domains; you cannot type an arbitrary domain.

To place people by **group**, use a [provisioning rule](#provisioning-rules-scim).

Rules are evaluated from top to bottom, and the first match wins. Only one rule can exist for any given condition. Each rule shows a status line with diagnostics:

* **Last matched** (or **Never matched**) tells you when the rule most recently matched someone.
* A **target deactivated** badge means the rule points at an organization that has been deactivated. The rule is skipped during evaluation.
* A **stale value** badge means the condition refers to something that no longer exists, such as a domain removed from your verified list. The rule is skipped during evaluation.

### Provisioning rules (SCIM)

The console shows this section once SCIM is connected. Provisioning rules match on **directory groups** that your identity provider has synced, and decide which organization a user is placed in when your directory provisions or updates them. You choose groups from the synced list; a group that hasn't synced yet won't appear in the picker.

Provisioning rules work the same way as sign-in rules: they're an ordered list, the first match wins, and only one rule can exist per group. Adding, reordering, or removing provisioning rules can move already-placed users.

A provisioning rule doesn't place an account that is in no organization. Your tenant's first administrator starts that way, able to use the admin portal but not Claude, and so does one [added by email address](/docs/government/tenant-admin/admins#adding-a-tenant-administrator). A [sign-in rule](#sign-in-rules) for their email domain does place them, but it applies to everyone on that domain who signs in while it exists. A person with no account gets one in the rule's organization. A member of another organization whom your directory doesn't manage [moves to it](#when-rules-move-people). Removing the rule undoes neither. So add the rule, have the administrator sign out and back in, then remove it. Or contact Anthropic to place them.

### Add and remove rules

To add a rule, choose the match type (for sign-in rules), pick the value, choose the target organization, and click **Add rule**. New rules are added at the bottom of the list; reorder after adding if you need a different priority. To remove a rule, click **Remove** next to it and confirm.

### When rules move people

A move ends the person's active sessions. It doesn't revoke [admin API keys](/docs/government/org-admin/admin-api-keys) they created. They lose their seat and role in the organization they leave, join the new one as a User or in the role its group mappings give them, and are reseated according to its available seats. Their account itself is kept. Because the Claude desktop app stores conversations on each person's own device, a move does not affect desktop chat history. See [Data storage and retention](/docs/government/security/security-and-data-handling#data-storage-and-retention).

Because sign-in rules run every time, a rule change has these effects on people who already exist:

* If a person now matches a rule that points to a different organization, they are moved on their next sign-in, unless another case in this list applies.
* If a person is a [Primary Owner](/docs/government/org-admin/users#understanding-roles) of their organization, they are moved only when they are also a [tenant administrator](/docs/government/tenant-admin/admins) and that organization has another active Primary Owner.
* Removing an identity provider group rule (listed as **Anyone with IdP group**), or moving it lower, can move people already in its organization at their next sign-in.
* If a person no longer matches any rule (for example, you removed the only rule that covered them), they keep their current organization and can still sign in. The no-match refusal applies only to people who have no account yet.
* If a person's account is managed by your directory (that is, it was created or linked through SCIM), sign-in rules do **not** move them. Directory-managed accounts are moved only by provisioning rules.

## When someone cannot sign in

### Preview routing

Enter an email address to see how that person would be routed, without changing anything. For a person who already has an account, the preview shows which rule matches them, not [whether they are moved or refused](#when-rules-move-people).

The result lists the rules in order with the outcome for each, for sign-in and, when SCIM is connected, for directory provisioning.

### Unplaced users

* **Rejected sign-ins** lists people who tried to sign in and were turned away, for example because no rule matched them. Each entry shows who tried and when. These records are kept so you can see who's trying and failing to get in. Click **Test in preview** to load that person's email into the preview. Click **Clear** to delete the record, or **Clear all** to remove every entry. Clearing does not block the person; a fresh entry appears if they are refused again.
* **Synced, not routed**, in the **Provisioning rules (SCIM)** section, lists directory entries not yet linked to an account. A new person here can sign in once a sign-in rule covers them or a provisioning rule places them. Someone who already has an account keeps signing in. To place the people in a group, add a provisioning rule that covers it. If someone in the group already has an account in another organization, the rule can [move them](#when-rules-move-people), unless they are a Primary Owner. The rule doesn't place an [account in no organization](#accounts-in-no-organization). People on a domain you haven't verified aren't placed, and people whose mapped tier has no free seats wait for one, as described under [How mappings are applied](/docs/government/org-admin/provisioning#how-mappings-are-applied).

Once a person is placed, their entries in these lists are cleaned up automatically.

### Sign-in error pages

The table shows what a person may see when sign-in fails, and what to do about it.

| What the person sees | What it means | What to do |
| - | - | - |
| "We couldn't find an organization for that email." | The address's domain is not a verified domain of any active tenant. Until Anthropic finishes setting up your tenant, everyone sees this | Verify the domain under [Domains](#domains). If no administrator can sign in, contact your Anthropic representative |
| "Single sign-on isn't configured for your organization yet." | The domain is verified, but no identity provider is connected | Connect [single sign-on](#single-sign-on). Primary Owners and tenant administrators can use the [emailed link](#emailed-sign-in-link) |
| **Almost there**: "You signed in successfully, but you haven't been added to an organization yet." | Your identity provider signed them in, but no routing rule matched, or the rule's organization is deactivated | Find them under **Rejected sign-ins** and add a [rule](#routing-rules) that covers them |
| **Signed in with a different account** | Your identity provider returned another address than the one they typed | They can continue as the returned address. If sign-in then finds no organization, verify that address's domain, or correct the address your provider sends |
| **Email address missing** | Your identity provider didn't send an email address | Add an email attribute or claim in your identity provider, or name it under [Attribute mapping](#attribute-mapping-advanced) |
| **Account deactivated** | Their account or directory entry is deactivated | Reactivate them: see [Deactivated users](/docs/government/org-admin/users#deactivated-users). If you can't, contact your Anthropic representative |
| "Invalid signature in response from identity provider" | Your provider doesn't sign the assertion (required once you save the SAML section), or its signing certificate expired or isn't the one in your saved metadata | For an unsigned assertion, set your provider to sign it; no change is needed in Claude for Government. Otherwise renew the certificate if it expired, then paste the new metadata under [Connect with SAML](#connect-with-saml) |
| "Login timeout. Please sign in again." | A SAML response that arrives outside its validity period, or names the wrong audience, can produce this page right after the person signs in at your provider | Check the clock on each identity provider server you run, and set the audience in your provider to your [**SP Entity ID / Audience**](#register-in-your-identity-provider) |
| **Sign-in not completed** | The sign-in was canceled, or the exchange with your identity provider failed | Run **Test sign-in**, which names the likely cause |