# Organizations
Source: https://claude.com/docs/government/tenant-admin/organizations

See every organization in your tenant, open an organization's admin view, add an organization and get it ready for people, and copy user email addresses.

> **Who this is for:** Tenant administrators who create and oversee the organizations within their agency's deployment.

## How organizations work

An **organization** is a workspace that holds a set of users, a set of seats, its own spend caps, and its own product settings. A user never belongs to more than one organization at a time, and each organization is linked to exactly one **billing account** (the credit and seat pool that funds it). Organizations share the tenant's sign-in and provisioning setup.

> [!NOTE]
>
> Which organization a user joins isn't controlled on this page. You set that with the routing rules on the [Identity and access](/docs/government/tenant-admin/identity-and-access) page.

## The organization list

Clicking an organization's name opens its organization admin view. When you do this you are acting as an Owner of that organization and can manage its users, seats, and settings. Unless the organization [manages its own billing account](/docs/government/org-admin/billing#seats), you can also grant or remove its [Primary Owner role](/docs/government/org-admin/users#understanding-roles) on its Users page.

To email everyone in your tenant, or in one organization, click **Copy user email addresses** at the top of the page. The page that opens lists the email addresses of everyone except deactivated users, for the whole tenant and for each organization.

## Adding an organization

Expand the **Add organization** section to create a new organization. You'll provide the following:

* **Name** is what the organization will be called. To rename an organization, contact Anthropic.
* **Primary Owner email (optional)** creates an account for the organization's first [Primary Owner](/docs/government/org-admin/users#understanding-roles). Use it only for someone who has no account in your tenant yet, at an address on one of your verified domains. No invitation is sent, so let them know [where to sign in](/docs/government/tenant-admin/identity-and-access#where-sign-in-starts). If you leave it blank, you [manage the organization yourself](#the-organization-list). Once people join, you can make one of them Primary Owner on its **Users** page.
* **Billing account** is where the organization's credits and seats come from. Several organizations can share one. Contact Anthropic if the account you need isn't listed, or to change an organization's account later.

### After you add an organization

The new organization appears in the list immediately and you can click through to its organization admin view. Before people can use it:

* Add a routing rule on the [Identity and access](/docs/government/tenant-admin/identity-and-access) page so that the right people are placed in the new organization when they sign in or are provisioned. A rule can also [move people](/docs/government/tenant-admin/identity-and-access#when-rules-move-people) who are already in another organization.
* Give it seats on the [Seats](/docs/government/tenant-admin/seats) page. If its billing account has no pool of seats, it needs [a seat tier of its own](/docs/government/org-admin/seat-tiers#creating-a-self-managed-tier) instead.
* If you want to limit how much the new organization can spend from its billing account, set a spend cap on it on the [Billing](/docs/government/tenant-admin/credits) page. With no cap, the account's balance is the only limit.
* If its people still need to import from Claude for Government Web, [check that the import is enabled](/docs/government/moving-from-web#the-claude-for-government-web-import) in the new organization.

## Deactivating an organization

You cannot delete an organization from this page. If an organization is no longer needed, contact Anthropic to have it deactivated. Routing rules that target a deactivated organization stop matching. The users still in it are deactivated with it and cannot sign in. Reactivating the organization later does not necessarily reactivate them.