# Tenant administration
Source: https://claude.com/docs/government/tenant-admin/overview

Manage the settings that apply across your whole agency: organizations, identity and sign-in, and how seats are distributed and spend caps are set.

> **Who this portal is for:** Tenant administrators who manage their agency's overall Claude for Government deployment across every organization. If you manage a single organization, see the [Organization administration](/docs/government/org-admin/overview) guide instead.

The tenant admin portal is where you manage the things that apply across every team using the service: identity, organization routing, seats, spend caps, and tenant-wide product settings.

## Tenants and organizations

For how your tenant, its organizations, and billing accounts fit together, see [How your deployment is organized](/docs/government/overview#how-your-deployment-is-organized).

The [**organization admin**](/docs/government/org-admin/overview#who-can-access-it) portal is where each organization's own owners manage that organization's users, seats, and settings. As a tenant administrator, you can open any organization's admin view from the [Organizations](/docs/government/tenant-admin/organizations) page, or you can use the **Switch to org view** link at the bottom of every tenant admin page.

## Who can use this portal

Only **tenant administrators** can open the tenant admin portal. Tenant administrators are a specific list of people that are managed on the [Admins](/docs/government/tenant-admin/admins) page, and this list is separate from any role someone holds inside an organization. If you need tenant-level access, ask an existing tenant administrator to add you on the [Admins](/docs/government/tenant-admin/admins) page.

## Getting set up for the first time

The [setup wizard](/docs/government/tenant-admin/setup-wizard) walks you through setting up a new tenant step by step. You reach it through the **Resume setup** banner that appears above the navigation until your tenant is fully set up. Add at least one more tenant administrator on the [Admins](/docs/government/tenant-admin/admins) page so that you are not the only person with tenant-level access.

## Pages in this portal

* **[Organizations](/docs/government/tenant-admin/organizations)**: see every organization in your tenant, open any organization's admin view, and create new organizations
* **[Identity and access](/docs/government/tenant-admin/identity-and-access)**: connect [single sign-on](/docs/government/tenant-admin/identity-and-access#single-sign-on), manage the [SCIM provisioning](/docs/government/tenant-admin/identity-and-access#scim-provisioning) token, write the [routing rules](/docs/government/tenant-admin/identity-and-access#routing-rules) that place users into organizations, and find out [why someone cannot sign in](/docs/government/tenant-admin/identity-and-access#when-someone-cannot-sign-in)
* **[Analytics](/docs/government/tenant-admin/analytics)**: see usage and estimated spend by organization, member, product, or model, and download the figures as CSV files
* **[Seats](/docs/government/tenant-admin/seats)**: distribute the seats in each billing account's pool to the organizations that account funds
* **[Billing](/docs/government/tenant-admin/credits)**: see each billing account's balance and set spend caps that limit how much each organization can draw from it
* **[Readiness](/docs/government/tenant-admin/readiness)**: see what is blocking your organizations from using Claude and where each item is resolved
* **[Config](/docs/government/tenant-admin/configuration)**: set product settings that apply to every organization, and optionally lock them so organizations can't override them
* **[Admins](/docs/government/tenant-admin/admins)**: manage who has access to this tenant admin portal
* **Admin API keys**: create and revoke API keys that [stream audit events](/docs/government/org-admin/compliance-api) for every organization in your tenant, together with tenant-level activity, to a SIEM or log management system, or that [read usage and estimated cost](/docs/government/tenant-admin/usage-keys) across organizations. Where this tab is **Compliance API keys**, its keys stream audit events only

Some tabs, such as **Billing**, appear in the navigation only when they are available to your tenant.