# Readiness
Source: https://claude.com/docs/government/tenant-admin/readiness

Readiness checks for your tenant and its organizations: what the checks on domains, routing rules, sign-in failures, and billing mean, and who clears them.

> **Who this is for:** Tenant administrators who are setting up a deployment, or who need to find out why users in any organization are unable to use Claude.

The **Readiness** page shows what is blocking your organizations from using Claude and where each item is resolved. To open it, go to **Settings > Readiness** in the tenant admin portal. You would normally work through it once during initial setup and then return whenever the **Settings** menu shows a notification dot. The dot means a required step is unfinished.

In each checklist, the first unfinished required step shows why it is blocked, and either offers a button that takes you to the page where the fix is made or names who it is waiting on, such as **Waiting on Anthropic**. Other unfinished steps are under **Also review**, each with its reason. Check them too if people can't use Claude.

When a step is something only Anthropic can do, such as adding credits or reactivating an organization, contact your Anthropic representative to move it forward.

## Tenant-level checks

These checks cover the things every organization in your tenant depends on. The table shows what a check means when it is unfinished, and who can clear it.

| Check | What it means | Who clears it |
| - | - | - |
| **Register a domain** | Until at least one domain is verified, only tenant administrators can sign in, by [emailed link](/docs/government/tenant-admin/identity-and-access#emailed-sign-in-link). | You, under [Domains](/docs/government/tenant-admin/identity-and-access#domains) |
| **Add a routing rule** | Until at least one rule points at an active organization, people who don't yet have an account are turned away. | You, under [Routing rules](/docs/government/tenant-admin/identity-and-access#routing-rules). If your tenant has no active organization, create one on the [Organizations](/docs/government/tenant-admin/organizations) page first |
| **Fund the billing account** | No billing account linked to an active organization has a positive balance. | Funding is arranged with Anthropic |
| **Configure the seat pool** | No billing account has a seat pool yet, so the [Seats](/docs/government/tenant-admin/seats) page has no seats on Anthropic-managed tiers for you to distribute. Organizations can still give their users seats on any [self-managed seat tiers](/docs/government/org-admin/seat-tiers) they create themselves. | The pool is configured by Anthropic |
| **Set up SCIM provisioning** | No directory is connected. Connecting one is optional. | You, under [SCIM provisioning](/docs/government/tenant-admin/identity-and-access#scim-provisioning) |
| **Review sign-in failures** | People tried to sign in and were turned away. | You, under [Unplaced users](/docs/government/tenant-admin/identity-and-access#unplaced-users) |
| **Fix the identity provider's email attribute** | Sign-in attempts were refused because your identity provider didn't send an email address. | You, in your identity provider's sign-in configuration or under [Attribute mapping](/docs/government/tenant-admin/identity-and-access#attribute-mapping-advanced) |

If your tenant has a single active organization, checks from [that organization's Readiness page](/docs/government/org-admin/readiness#what-the-checks-mean) appear in the same list.

**Connect single sign-on** shows only on the [setup wizard](/docs/government/tenant-admin/setup-wizard)'s Finish step. Until you connect it under [Single sign-on](/docs/government/tenant-admin/identity-and-access#single-sign-on), only Primary Owners and tenant administrators can sign in, by [emailed link](/docs/government/tenant-admin/identity-and-access#emailed-sign-in-link).

## Organizations

When your tenant has more than one active organization, a card lists each one as **Ready** or with the step that blocks it.

Expanding a row loads that organization's full checklist inline. The steps are the same ones described on the [organization Readiness page](/docs/government/org-admin/readiness), and any buttons you click here act on that organization, not the one you are currently viewing in the organization admin portal.

Deactivated organizations appear here with their reactivation status. An organization whose billing account is retired must be assigned a new one by Anthropic before it can be reactivated.