# Seats
Source: https://claude.com/docs/government/tenant-admin/seats

Divide each billing account's seat pool among the organizations it funds, and see who can change an allocation and why a change is refused.

> **Who this is for:** Tenant administrators who distribute purchased seats to the organizations in their deployment.

## How seats are organized

A **seat** is what entitles one person to use Claude. Every seat belongs to a [**seat tier**](/docs/government/org-admin/seat-tiers#the-tier-list).

Anthropic sets up your [billing accounts](/docs/government/tenant-admin/credits#how-billing-works). Each organization must be linked to exactly one, and several can share one. If an account has a pool of seats, you divide it on this page among the organizations it funds. Organization owners then assign seat tiers to users individually or by [directory group](/docs/government/org-admin/provisioning). Organizations that [create their own seat tiers](/docs/government/org-admin/seat-tiers#creating-a-self-managed-tier) don't need a pool.

If you need more seats in a pool, or a new tier added to it, contact Anthropic.

## Change seat allocations

On the **Seats** page in the tenant admin portal, edit the number fields under an organization's name and click its **Save**. Changes take effect immediately.

The save is rejected in cases such as these:

* The account's organizations would together hold more seats than the pool has for a tier.
* You try to reduce a tier below the number of people already seated on it in that organization. Ask the organization's owners to unassign people from that tier first, then reduce the allocation.

To move seats between organizations on the same billing account, lower one and raise the other. If no seats remain in the pool, save the reduction first, then the increase.

If an account shows **Managed by** and an organization's name in place of the number fields, that organization's [Primary Owners](/docs/government/org-admin/users#understanding-roles) manage the account's seats.

## Limit a seat tier to some organizations

An organization can place people on a tier from the pool only while it holds seats on that tier. If you can [change the account's seat allocations](#change-seat-allocations), do this for each organization that shouldn't use a tier:

1. If the organization uses the tier, give it enough seats on another one. Then ask its owners to move their [group mappings](/docs/government/org-admin/provisioning#group-to-seat-tier), the [**New members start here**](/docs/government/org-admin/seats#how-seats-are-assigned-automatically) mark, and [anyone still on the tier](/docs/government/org-admin/users#assigning-a-seat-tier) to that one.
2. On the **Seats** page in the tenant admin portal, set the tier to 0 under the organization's name and click its **Save**.

The organization's owners can still see the tier among the [tiers that the organization has no seats on](/docs/government/org-admin/seat-tiers#the-tier-list).

## How seats affect new users

A new person placed in an organization (by a routing rule on the [Identity and access](/docs/government/tenant-admin/identity-and-access) page) can be given a seat automatically: see [How seats are assigned automatically](/docs/government/org-admin/seats#how-seats-are-assigned-automatically).