# Tenant setup wizard
Source: https://claude.com/docs/government/tenant-admin/setup-wizard

Set up a new tenant in order: verify a domain, connect single sign-on, add an organization, give it seats, and add the routing rule that lets people sign in.

> **Who this is for:** Tenant administrators who have just been given access to a new Claude for Government deployment and need to get it ready for the rest of their agency.

The setup wizard walks you through the things that need to be in place before everyone else can use Claude: a verified email domain, a connection to your identity provider, at least one organization, seats for that organization, and a routing rule that places people in it.

Before single sign-on is connected, you sign in with a single-use link that the sign-in page emails to you on request. See [Emailed sign-in link](/docs/government/tenant-admin/identity-and-access#emailed-sign-in-link). Until the required steps are complete, a **Resume setup** banner appears at the top of the tenant admin pages, and its button opens the wizard. If you land in another view, use the footer links to reach the tenant view.

Every step in the wizard edits the same settings as the matching page in the full admin portal. You can leave the wizard at any point using **Continue later**.

## Wizard steps

### Welcome step

The first step is a read-only summary of what Anthropic has already set up for you. If a detail looks wrong (for example, the tenant name is misspelled), contact Anthropic before going further, because the tenant name cannot be changed from the portal.

### Domains step

<video aria-label="Video walkthrough: Verify your domain and connect single sign-on" />

Video: Verify your domain and connect single sign-on (1 min 44 s). Narrated with an AI-generated voice, with on-screen captions.

[Transcript](/docs/government/video-walkthroughs#verify-your-domain-and-connect-single-sign-on)

The video also covers the Single sign-on step. For later steps, see [Video walkthroughs](/docs/government/video-walkthroughs#admin-series).

Claude for Government looks at the domain of a person's email address to decide which tenant they belong to, so at least one verified domain must be registered before anyone else can sign in. If Anthropic already verified the domain you plan to use, you can move straight on to the next step. To add another domain, see [Domains](/docs/government/tenant-admin/identity-and-access#domains), and read its warning first, so that you can still sign in.

### Single sign-on step

Until single sign-on is connected, only tenant administrators and Primary Owners can sign in, by [emailed link](/docs/government/tenant-admin/identity-and-access#emailed-sign-in-link). The full field reference for both protocols is on the [Identity and access](/docs/government/tenant-admin/identity-and-access#single-sign-on) page.

Once single sign-on is connected, people [sign in from a Claude app or the web portal](/docs/government/tenant-admin/identity-and-access#where-sign-in-starts), and Claude for Government sends them to your provider from there. After connecting, use **Test sign-in** on this step to check that it works.

### Provisioning step

This step is optional, though highly recommended. If your identity provider supports SCIM, you can connect it here so that accounts are created automatically. To connect it, see [SCIM provisioning](/docs/government/tenant-admin/identity-and-access#scim-provisioning). This step labels the SCIM base URL **Tenant URL**.

You do not have to finish the provider-side setup before moving on. Once your provider has pushed at least one group, you can add provisioning rules that place people by group membership on the [Identity and access](/docs/government/tenant-admin/identity-and-access#provisioning-rules-scim) page.

### Organizations step

You need at least one organization before you can route anyone anywhere. If Anthropic already created one, this step lists it and you can move on. To add one, fill in the **Add organization** form, described under [Adding an organization](/docs/government/tenant-admin/organizations#adding-an-organization).

### Seats and spend caps step

This step lets you give each organization seats and, optionally, a spend cap. It shows a seat-count field for the first seat tier. For per-tier control, use the full [Seats](/docs/government/tenant-admin/seats) page after setup. If the step says there are no seats to distribute, continue. Each organization then needs [a seat tier of its own](#seat-tiers-and-products-steps) before its members can use Claude. You can adjust caps later from the tenant [Billing](/docs/government/tenant-admin/credits) page.

### Routing step

Routing rules decide which organization a person lands in when they sign in. A new person who does not match any rule cannot sign in at all, so you need at least one rule that covers your users. A single rule that maps your main email domain to your main organization is enough to get started. To add one, use the form:

* In the **If** field, choose **Anyone with email domain**, and in the second field pick the domain.
* In the **Then place in** field, pick the organization.
* Click **Add rule**.

A domain rule that covers your own address places you in that organization too, as a User, at your next sign-in. You keep tenant administration. If no domain rule covers your address, see [how to join an organization yourself](/docs/government/tenant-admin/identity-and-access#accounts-in-no-organization).

Rules that match directory groups pushed over SCIM are managed on the full [Identity and access](/docs/government/tenant-admin/identity-and-access#routing-rules) page, which also has a preview tool for testing where a specific email address would land.

### Seat tiers and Products steps

In a tenant with one active organization, the wizard includes the **Seat tiers** and **Products** steps. With more than one, each organization's owner completes them in their own [organization setup wizard](/docs/government/org-admin/setup-wizard), which describes both. The optional **Products** step sets which Claude products your members can sign in to, such as Claude Desktop, Claude Code, and Claude for Microsoft 365.

Seat tiers set each person's spend limits. To [see or change your seat tiers](/docs/government/org-admin/seat-tiers) after setup, select **Switch to org view** in the page footer and go to **People > Tiers**.

### Finish step

The last step shows a live readiness checklist. For what the checks mean, see [Readiness](/docs/government/tenant-admin/readiness#tenant-level-checks). **Connect single sign-on** isn't a required step, but members can't sign in until you connect it.

The wizard reads the live state of your tenant, so if something changes later (for example, you remove your only routing rule), the **Resume setup** banner reappears on the tenant admin pages until the checklist is satisfied again.