# Tenant restrictions
Source: https://claude.com/docs/government/tenant-admin/tenant-restrictions

Restrict which Claude for Government tenants can be reached from your agency's network by having your network proxy inject an allowlist header.

> **Who this is for:** IT and network administrators who operate their agency's outbound web proxy or secure web gateway and want to prevent users on that network from signing in to Claude for Government with a different agency's account.

Tenant restrictions let you limit which Claude for Government tenants can be reached from your network. Your network appliance adds a header to every outbound request listing the tenants you allow, and Claude for Government refuses any request that authenticates as a tenant not on that list.

This is useful when people on your network may hold accounts in more than one agency's tenant (for example, a contractor who supports several agencies) and you need to ensure that work done from your network stays within your own tenant.

There is nothing to enable on the Claude for Government side. The restriction is activated entirely by the presence of the header on the request, so it takes effect the moment your proxy begins injecting it and only for traffic that passes through that proxy.

## How it works

Your agency's network appliance (a forward proxy, secure web gateway, or similar device that can inspect and modify HTTPS traffic) injects an `Anthropic-Allowed-Tenant-Ids` header on every request it forwards to Claude for Government. The header value is a comma-separated list of tenant IDs.

On each request, Claude for Government compares the authenticated user's tenant against the list in the header. When the header is present and the user's tenant is not on the list, the request is refused. When the header is absent, no restriction applies.

The check covers every way a user can reach Claude for Government:

* The web application, including the tenant and organization admin portals
* The desktop application
* Claude Code
* The Claude for Microsoft 365 add-ins
* Direct API calls
* SCIM directory provisioning, the [Compliance API](/docs/government/org-admin/compliance-api), and the [Analytics API](/docs/government/org-admin/analytics-api)

The same check applies at sign-in, so a user signing in to a tenant that is not on the list sees the refusal at the sign-in screen rather than after authentication completes.

> [!NOTE]
>
> A tenant restriction can only narrow access. A user still needs valid credentials for a tenant on the list; the header never grants access to a tenant the user does not already belong to.

## Configure your network proxy

Configure your appliance to do both of the following on every request to your Claude for Government domains:

1. **Remove** any `Anthropic-Allowed-Tenant-Ids` header that arrived from the client.
2. **Set** a single `Anthropic-Allowed-Tenant-Ids` header to your allowlist value.

> [!WARNING]
>
> Your appliance must remove the incoming header before setting its own. If the appliance only appends, ordinary traffic still works, so the misconfiguration is not obvious. A client that supplies its own value can then reach the server with both values, which either bypasses the restriction or causes that client's requests to fail, depending on how the appliance merges the two. Most secure web gateway products have a distinct "set" or "overwrite" action that removes and replaces in one step; use that rather than "append" or "add".

Apply the rule to requests for the Claude for Government domains provided to you during onboarding, as well as your agency's own custom domain if you have one. Because Claude for Government is served over HTTPS, your appliance must perform TLS inspection for these hosts so that it can add the header to the encrypted request.

Requests that do not pass through your appliance (for example, from a device that is off your network) do not carry the header and are not restricted. Pair this feature with your existing controls that ensure managed devices route through the appliance.

## Header format

The header name is `Anthropic-Allowed-Tenant-Ids`. Header names are not case-sensitive, so your appliance may send the name in any casing.

The value is one or more tenant IDs separated by commas. A tenant ID has the form `umb_` followed by a lowercase UUID with dashes. The `umb_` prefix is optional, and whitespace around each ID is ignored. The UUID must be lowercase; an uppercase or mixed-case value is rejected as invalid.

```text theme={null}
Anthropic-Allowed-Tenant-Ids: umb_00000000-0000-4000-8000-000000000000
```

For more than one tenant, separate the IDs with commas:

```text theme={null}
Anthropic-Allowed-Tenant-Ids: umb_00000000-0000-4000-8000-000000000000, umb_11111111-1111-4111-8111-111111111111
```

### Finding your tenant ID

Anthropic provides your tenant ID during onboarding. If you do not have it on hand, contact Anthropic support and ask for the tenant ID for your deployment.

## What a blocked user sees

A user who tries to sign in to a tenant that is not on your allowlist sees a refusal page titled **This account isn't permitted from this network**, with guidance to sign in with an authorized account or contact their IT administrator.

A user who is already signed in when the restriction takes effect, or whose application makes a request in the background, receives an error in the product reading **Your organization restricts which accounts can be used from this network. Contact your IT administrator.** Direct API calls return HTTP 403 with the error code `tenant_restriction_violation` and the message `Access restricted by network policy. Contact your IT administrator.`

The refusal does not tell the user which tenants are permitted. Keep a record of your allowlist alongside your proxy configuration so that your help desk can answer user questions without inspecting the appliance.

## How invalid headers are handled

Claude for Government rejects malformed headers so that a misconfigured proxy fails visibly rather than silently allowing everything through. A request is rejected with HTTP 400 and the error code `tenant_restriction_header_invalid` when any of the following is true:

* The header is present but empty, or contains only whitespace or commas.
* Any value in the list is not a valid tenant ID.
* The list contains more than 64 tenant IDs.
* The request carries more than one `Anthropic-Allowed-Tenant-Ids` header.

A request with no `Anthropic-Allowed-Tenant-Ids` header at all is not restricted.

## Verifying the configuration

You can confirm the restriction is working before rolling it out broadly.

To confirm a block, temporarily set the proxy's allowlist to a tenant ID you do not own (any validly formatted ID works), then sign in to your own tenant from a browser that routes through the proxy. You should see the **This account isn't permitted from this network** refusal page. A direct API request in the same configuration should return HTTP 403 with the error code `tenant_restriction_violation`.

To confirm normal access, set the proxy's allowlist to your real tenant ID and repeat the request. It should succeed.

To confirm the appliance is overwriting rather than appending, have the test client send its own `Anthropic-Allowed-Tenant-Ids` header with your real tenant ID while the proxy's allowlist is set to an ID you do not own. The request should still return 403 (the proxy's value wins), not 400 (two headers reached the server) or 200 (the client's value reached the server).

## Things to know

* Personal Claude accounts use `claude.ai`, which is a separate host from the Claude for Government service. A personal account cannot sign in to Claude for Government, and a Claude for Government account cannot sign in to `claude.ai`. The header-based restriction on this page applies only to Claude for Government traffic; it does not govern access to `claude.ai`.