# Tenant usage keys
Source: https://claude.com/docs/government/tenant-admin/usage-keys

Create a key that reads usage and estimated cost across organizations in your tenant through the Analytics API, as one total or by organization.

> **Who this is for:** Tenant administrators, and the teams who need usage and estimated cost for several organizations in their own tools. For a single organization's figures, see the [Analytics API](/docs/government/org-admin/analytics-api) page instead.

A tenant usage key lets a script read usage and estimated cost across organizations in your tenant through the [Analytics API](/docs/government/org-admin/analytics-api), as one total or by organization. It doesn't return members' names, email addresses, or IDs. It also doesn't return conversation content, files, or anything your users type into Claude. Tenant usage keys are in beta.

## Create a tenant usage key

1. In the [tenant admin portal](/docs/government/tenant-admin/overview), go to **Settings > Config**, expand **Tenant usage keys** under **Admin Console**, turn on its switch, and click **Save changes**. If you don't see the setting, contact your Anthropic representative.
2. Go to **Settings > Admin API keys**, and under **This key can read**, select **Usage and cost reports**.
3. Enter a name and click **Create key**.
4. Copy the key and store it somewhere safe before you click **Done**. The full key is shown only once.

[Rotate or revoke](/docs/government/org-admin/admin-api-keys#rotate-or-revoke-a-key) a key to replace or stop it. Turning off the **Tenant usage keys** setting for the tenant refuses these keys' requests without revoking the keys.

## Organizations that a tenant usage key reads

While **Tenant usage keys** is on for the tenant, a tenant usage key can read every organization in it that isn't excluded, whether active or deactivated. It can also read usage from before the setting was turned on.

Unless you [lock](/docs/government/config/overview#locks) **Tenant usage keys** on for the tenant, an organization is excluded when either of these is true on its own **Config** page:

* **Tenant usage keys** is saved as off.
* **Analytics API** is saved as off, the tenant hasn't locked it on, and **Tenant usage keys** isn't saved as on.

An **Analytics API** setting that's off only by default or from the tenant doesn't exclude an organization.

A request that covers an excluded organization returns a 400 error. To avoid the error:

* **Read the other organizations**: add `allow_excluded_organizations=true`, or list the organizations to read in `organization_ids[]`. With `organization_ids[]`, an organization that you don't name, such as one created later, is left out of the response without an error.
* **Read every organization**: on the [tenant Config page](/docs/government/tenant-admin/configuration), choose [**Must use this value**](/docs/government/config/overview#locks) for **Tenant usage keys** and save.

## Send a request with a tenant usage key

Send requests to the same paths and with the same headers as in [Send a request to the Analytics API](/docs/government/org-admin/analytics-api#send-a-request-to-the-analytics-api). The Analytics API's parameters work the same way, except for these:

* **Days**: set `starting_at`, and `ending_at` if you send it, to midnight UTC. Leave out `time_bucket_width` or set it to `1d`. Today (in UTC) is left out of a range that includes it. Yesterday can be read from 01:00 UTC today, and until then a range that covers it returns a 400 error.
* **Members**: `group_by[]=actor`, `actor_ids[]`, and `exclude_deleted_users` return a 400 error.

For figures by member or by hour, use an [organization's key](/docs/government/org-admin/analytics-api#get-access-to-the-analytics-api).

These parameters work only with a tenant usage key:

| Parameter | Description |
| - | - |
| `group_by[]=organization_id` | Splits the rows by organization. |
| `organization_ids[]` | Reads only these organizations, given by the `id` values in the response's `organizations`. Up to 100. |
| `allow_excluded_organizations` | `true` reads the other organizations when the request covers an [excluded](#organizations-that-a-tenant-usage-key-reads) one. |

This request returns the estimated cost of each organization for October:

```http theme={null}
GET https://<claude-for-government-host>/gateway-api/v1/organizations/analytics/cost?starting_at=2026-10-01T00:00:00Z&ending_at=2026-11-01T00:00:00Z&group_by[]=organization_id
x-api-key: <your-tenant-usage-key>
anthropic-beta: analytics-usage-cost-2026-08-24
```

For your full address and a sample curl command, go to **Settings > Admin API keys** in the tenant admin portal.

## Response fields for tenant usage keys

The [example request](#send-a-request-with-a-tenant-usage-key) returns a response like this one, shortened to one row, one organization, and three of the `group` fields:

```json theme={null}
{
  "data": [
    {
      "starting_at": "2026-10-01T00:00:00Z",
      "ending_at": "2026-11-01T00:00:00Z",
      "group": {
        "product": null,
        "model": null,
        "organization_id": "org_00000000-0000-0000-0000-000000000000"
      },
      "cost": {
        "currency": "USD",
        "amount": "43157.180000",
        "list_amount": "43157.180000",
        "requests": 4698
      }
    }
  ],
  "has_more": false,
  "next_page": null,
  "data_refreshed_at": "2026-11-07T00:00:00Z",
  "organizations": [
    {
      "id": "org_00000000-0000-0000-0000-000000000000",
      "name": "Field Services",
      "deactivated": false,
      "billing_account_id": "proc_00000000-0000-0000-0000-000000000000",
      "billing_account_name": "Operations",
      "included": true,
      "excluded_because": null
    }
  ]
}
```

`amount` is in US cents, and [leaves out usage on Anthropic-managed tiers](/docs/government/org-admin/analytics-api#what-the-estimated-cost-covers).

Besides the [Analytics API's response fields](/docs/government/org-admin/analytics-api#read-the-response), a response to a tenant usage key has these:

| Field | Description |
| - | - |
| `group.organization_id` | The organization, or `null` if you don't group by it. |
| `organizations` | Each organization that the request covers, including ones with no usage and excluded ones, with its `id`, `name`, and `deactivated` status. |
| `billing_account_id`, `billing_account_name` | In `organizations`, the [billing account](/docs/government/overview#billing-accounts) that the organization uses today. Earlier usage may have been billed to another account. |
| `included`, `excluded_because` | In `organizations`, `included` is `false` for an [excluded](#organizations-that-a-tenant-usage-key-reads) organization, and `excluded_because` names the setting that excluded it: `tenant_usage_keys_off` or `analytics_api_off`. An excluded organization's usage isn't in `data`, so a missing row doesn't mean zero for it. |

`data_refreshed_at` is a midnight UTC, or `null` when no day in the range can be read yet. Every day in your range is included once `data_refreshed_at` is at or after the `ending_at` that you sent. A day's figures can still rise after that, so keep a copy of the figures that you report.

## Rate limits for tenant usage keys

Send at most six requests per minute across your tenant usage keys, and at most two at the same time. Each page of results takes one request. A request over the rate limit returns a [429 error](/docs/government/org-admin/analytics-api#troubleshoot-errors).

## Troubleshoot tenant usage key errors

Requests with a tenant usage key can return these errors. For other errors, see [Troubleshoot errors](/docs/government/org-admin/analytics-api#troubleshoot-errors) on the Analytics API page.

| Status | Message or code | What to do |
| - | - | - |
| 400 | `tenant_usage_keys_disabled` | Turn on the **Tenant usage keys** setting, as in step 1 of [Create a tenant usage key](#create-a-tenant-usage-key). |
| 400 | `organization_excluded` or `all_organizations_excluded` | See [Organizations that a tenant usage key reads](#organizations-that-a-tenant-usage-key-reads). |
| 400 | `organization_ids[] may only contain this tenant's organizations` | Use the `id` values in the response's `organizations`. |
| 400 | `too_many_organizations` | The request covers more than 500 organizations. Name up to 100 in `organization_ids[]`. The **Organizations** page in the tenant admin portal shows each active organization's ID. |
| 400 | `whole_days_only` | Set `starting_at` and `ending_at` to midnight UTC, and leave out `time_bucket_width` or set it to `1d`. |
| 400 | `day_not_settled` | Send the request again after 01:00 UTC, or end the range before the day that the message names. |
| 400 | `<parameter> is not available to a tenant's key` | Leave out the parameter, or use an organization's key. |
| 401 | `invalid or revoked admin API key` | Check the key, or [create a new one](#create-a-tenant-usage-key). |
| 403 | `tenant_usage_keys_unavailable` | Anthropic has turned these keys off for your tenant. Contact your Anthropic representative. |
| 403 | `missing_scope` for `read:analytics` | [Create a key](#create-a-tenant-usage-key) with **Usage and cost reports** selected. |